# Connectors

## How tool references work

Plugin files use `~~category` as a placeholder for whatever tool the user connects in that category. For example, `~~cloud storage` might mean Box, Egnyte, or any other storage provider with an MCP server.

Plugins are **tool-agnostic** — they describe workflows in terms of categories (cloud storage, chat, office suite, etc.) rather than specific products. The `.mcp.json` pre-configures specific MCP servers, but any MCP server in that category works.

## Connectors for this plugin

| Category | Placeholder | Included servers | Other options |
|----------|-------------|-----------------|---------------|
| Calendar | `~~calendar` | Google Calendar | Microsoft 365 |
| Chat | `~~chat` | Slack | Microsoft Teams |
| Cloud storage | `~~cloud storage` | Box, Egnyte | Dropbox, SharePoint, Google Drive |
| CLM | `~~CLM` | — | Ironclad, Agiloft |
| CRM | `~~CRM` | — | Salesforce, HubSpot |
| Email | `~~email` | Gmail | Microsoft 365 |
| E-signature | `~~e-signature` | DocuSign | Adobe Sign |
| Office suite | `~~office suite` | Microsoft 365 | Google Workspace |
| Project tracker | `~~project tracker` | Atlassian (Jira/Confluence) | Linear, Asana |
