# Legal Productivity Plugin

An AI-powered productivity plugin for in-house legal teams, primarily designed for [Cowork](https://claude.com/product/cowork), Anthropic's agentic desktop application — though it also works in Claude Code. Automates contract review, NDA triage, compliance workflows, legal briefings, and templated responses -- all configurable to your organization's specific playbook and risk tolerances.

> **Disclaimer:** This plugin assists with legal workflows but does not provide legal advice. Always verify conclusions with qualified legal professionals. AI-generated analysis should be reviewed by licensed attorneys before being relied upon for legal decisions. The default playbook examples in this plugin reflect U.S. legal positions and jurisdictions (Delaware, New York, California). If you operate under different legal systems (EU, UK, Netherlands, Australia, etc.), you must customize the playbook in .claude/legal.local.md to reflect your jurisdiction's specific legal requirements, standard contract terms, and compliance obligations before relying on the plugin's analysis.

## Target Personas

- **Commercial Counsel** -- Contract negotiation, vendor management, deal support
- **Product Counsel** -- Product reviews, terms of service, privacy policies, IP matters
- **Privacy / Compliance** -- Data protection regulations, DPA reviews, data subject requests, regulatory monitoring
- **Litigation Support** -- Discovery holds, document review prep, case briefings

## Installation

```
claude plugin marketplace add anthropics/knowledge-work-plugins
claude plugin install legal@knowledge-work-plugins
```

## Quick Start

### 1. Install the plugin

```
claude plugin marketplace add anthropics/knowledge-work-plugins
claude plugin install legal@knowledge-work-plugins
```

### 2. Configure your playbook

Create a local settings file to define your organization's standard positions. This is where you encode your team's negotiation playbook, risk tolerances, and standard terms.

Create a `legal.local.md` file where Claude can find it:

- **Cowork**: Save it in any folder you've shared with Cowork (via the folder picker). The plugin finds it automatically.
- **Claude Code**: Save it in your project's `.claude/` directory.

```markdown
# Legal Playbook Configuration

## Contract Review Positions

### Limitation of Liability
- Standard position: Mutual cap at 12 months of fees paid/payable
- Acceptable range: 6-24 months of fees
- Escalation trigger: Uncapped liability, consequential damages inclusion

### Indemnification
- Standard position: Mutual indemnification for IP infringement and data breach
- Acceptable: Indemnification limited to third-party claims only
- Escalation trigger: Unilateral indemnification obligations, uncapped indemnification

### IP Ownership
- Standard position: Each party retains pre-existing IP; customer owns customer data
- Escalation trigger: Broad IP assignment clauses, work-for-hire provisions for pre-existing IP

### Data Protection
- Standard position: Require DPA for any personal data processing
- Requirements: Sub-processor notification, data deletion on termination, breach notification within 72 hours
- Escalation trigger: No DPA offered, cross-border transfer without safeguards

### Term and Termination
- Standard position: Annual term with 30-day termination for convenience
- Acceptable: Multi-year with termination for convenience after initial term
- Escalation trigger: Auto-renewal without notice period, no termination for convenience

### Governing Law
- Preferred: [Your jurisdiction]
- Acceptable: Major commercial jurisdictions (NY, DE, CA, England & Wales)
- Escalation trigger: Non-standard jurisdictions, mandatory arbitration in unfavorable venue

## NDA Defaults
- Mutual obligations required
- Term: 2-3 years standard, 5 years for trade secrets
- Standard carveouts: independently developed, publicly available, rightfully received from third party
- Residuals clause: acceptable if narrowly scoped

## Response Templates
Configure paths to your template files or define inline templates for common inquiries.
```

### 3. Connect your tools

The plugin works best when connected to your existing tools via MCP. Pre-configured servers include Slack, Box, Egnyte, Atlassian, and Microsoft 365. See [CONNECTORS.md](CONNECTORS.md) for the full list of supported categories and options.

## Commands

### `/review-contract` -- Contract Review Against Playbook

Review a contract against your organization's negotiation playbook. Flags deviations, generates redlines, and provides business impact analysis.

```
/review-contract
```

Accepts: file upload, URL, or pasted contract text. Will ask for context (your side, deadline, focus areas) and review clause-by-clause against your configured playbook.

### `/triage-nda` -- NDA Pre-Screening

Rapid triage of incoming NDAs against standard criteria. Categorizes as GREEN (standard approval), YELLOW (counsel review), or RED (significant issues).

```
/triage-nda
```

### `/vendor-check` -- Vendor Agreement Status

Check the status of existing agreements with a vendor across your connected systems.

```
/vendor-check [vendor name]
```

Reports on existing NDAs, MSAs, DPAs, expiration dates, and key terms.

### `/brief` -- Legal Team Briefing

Generate contextual briefings for your legal work.

```
/brief daily          # Morning brief of legal-relevant items
/brief topic [query]  # Research brief on a specific legal question
/brief incident       # Rapid brief on a developing situation
```

### `/respond` -- Generate Templated Response

Generate a response from your configured templates for common inquiry types.

```
/respond [inquiry-type]
```

Supported inquiry types include: data subject request, discovery hold, vendor question, NDA request, and custom categories you define.

## Skills

| Skill | Description |
|-------|-------------|
| `contract-review` | Playbook-based contract analysis, deviation classification, redline generation |
| `nda-triage` | NDA screening criteria, classification rules, routing recommendations |
| `compliance` | Privacy regulations (GDPR, CCPA), DPA review, data subject requests |
| `canned-responses` | Template management, response categories, escalation triggers |
| `legal-risk-assessment` | Risk severity framework, classification levels, escalation criteria |
| `meeting-briefing` | Meeting prep methodology, context gathering, action item tracking |

## Example Workflows

### Contract Review

1. Receive a vendor contract via email
2. Run `/review-contract` and upload the document
3. Provide context: "We are the customer, need to close by end of quarter, focus on data protection and liability"
4. Receive clause-by-clause analysis with GREEN/YELLOW/RED flags
5. Get specific redline language for YELLOW and RED items
6. Share the analysis with your deal team

### NDA Triage

1. Sales team sends an NDA from a new prospect
2. Run `/triage-nda` and paste or upload the NDA
3. Get instant classification: GREEN (route for signature), YELLOW (specific issues to review), or RED (needs full counsel review)
4. For GREEN NDAs, approve directly; for YELLOW/RED, address flagged issues

### Daily Brief

1. Start your morning with `/brief daily`
2. Get a summary of overnight contract requests, compliance questions, upcoming deadlines, and calendar items needing legal prep
3. Prioritize your day based on urgency and deadlines

### Vendor Check

1. Business team asks about a new engagement with an existing vendor
2. Run `/vendor-check Acme Corp`
3. See existing agreements, expiration dates, and key terms at a glance
4. Know immediately whether you need a new NDA or can proceed under existing terms

## MCP Integration

> If you see unfamiliar placeholders or need to check which tools are connected, see [CONNECTORS.md](CONNECTORS.md).

The plugin connects to your tools through MCP (Model Context Protocol) servers:

| Category | Examples | Purpose |
|----------|----------|---------|
| Chat | Slack, Teams | Team requests, notifications, triage |
| Cloud storage | Box, Egnyte | Playbooks, templates, precedents |
| Office suite | Microsoft 365 | Email, calendar, documents |
| Project tracker | Atlassian (Jira/Confluence) | Matter tracking, tasks |

See [CONNECTORS.md](CONNECTORS.md) for the full list of supported integrations, including CLM, CRM, e-signature, and additional options.

Configure connections in `.mcp.json`. The plugin gracefully degrades when tools are unavailable -- it will note gaps and suggest manual checks.

## Customization

### Playbook Configuration

Your playbook is the heart of the contract review system. Define your positions in `legal.local.md`:

- **Standard positions**: Your preferred contract terms
- **Acceptable ranges**: What you can agree to without escalation
- **Escalation triggers**: Terms that require senior review or outside counsel

### Response Templates

Define templates for common inquiries. Templates support variable substitution and include built-in escalation triggers for situations that should not use a templated response.

### Risk Framework

Customize the risk assessment matrix to match your organization's risk appetite and classification scheme.

## File Structure

```
legal/
├── .claude-plugin/plugin.json
├── .mcp.json
├── README.md
├── commands/
│   ├── review-contract.md
│   ├── triage-nda.md
│   ├── vendor-check.md
│   ├── brief.md
│   └── respond.md
└── skills/
    ├── contract-review/SKILL.md
    ├── nda-triage/SKILL.md
    ├── compliance/SKILL.md
    ├── canned-responses/SKILL.md
    ├── legal-risk-assessment/SKILL.md
    └── meeting-briefing/SKILL.md
```
